Loading

AI roles as Delegation outcomes

Lesson 730 min
In this lessonBy the end, you’ll be able to
  • Distinguish five common Delegation decision outcomes
  • Make more intentional decisions about whether AI-generated material appears in the final work the audience encounters
  • Map your own AI touchpoints to the roles they occupy

AI Roles as Delegation Outcomes

Loading

AI Roles as Delegation Outcomes · 7 min

SummaryTranscript

This video names the five shapes a Delegation decision tends to take. They split along one clear line: whether AI-generated material appears in the final work the audience encounters. No AI, Consultant, and Tool Builder sit on one side of the line. Co-Creator and Medium sit on the other.

Key takeaways

  • Five outcomes: No AI, Consultant, Tool Builder, Co-Creator, Medium.
  • The dividing line: does AI-generated material appear in the final work the audience encounters?
  • The roles are a vocabulary for decisions, and each role has its own Diligence profile.
Loading

Exercises

Where Your Practice Actually Sits

Map where AI actually shows up in your practice, then rehearse how a boundary could quietly be crossed.

Loading

Lesson reflection

  • Did anything in your touchpoint map surprise you, and had you been not-looking on purpose?
  • Which role felt most comfortable to claim, and which would you hesitate to say out loud to a client or peer? What is behind the hesitation?

What's next

The final lesson assembles everything you have built, the articulation, the lens analyses, the decision memo, and the role map, into the culminating artifact of the course: your personal AI use policy.