Claude Academy
Explore
Webinars
Loading
Quiz 1 of 1 · AI Fluency for creative work
Course quiz
Academy
/
Courses
/
AI Fluency for creative work
AI Fluency for creative work
Course quiz
Quiz
6 min
Loading
Previous lesson
Putting it all together
Up next
Completion badge
Quiz 1 of 1 · AI Fluency for creative work
Course quiz
Introduction
Welcome to AI Fluency for creative work
The Creative Lenses
The creative value lens
The production lens
The AI Fluency Framework
The 4D Framework
The Inner Loop
Description and Discernment
The Outer Loop
Delegation and Diligence
Putting it all together
AI roles as Delegation outcomes
Putting it all together
Conclusion and badge
Course quiz
Quiz
Completion badge