Loading
In this lessonBy the end, you’ll be able to
  • Describe your practice across what you make, how you make it, and how you work
  • Convert those descriptions into explicit standards you can evaluate work against, yours or an AI's
  • Test your standards against your own past work

Description and Discernment for Your Practice

Loading

Description and Discernment for Your Practice · 9 min

SummaryTranscript

This video examines your own creative practice using the inner loop of Description and Discernment: articulating what you do, how you do it, and how you work, and using that articulation to create explicit standards to evaluate work against.

Key takeaways

  • AI cannot serve a practice you have not described, and you cannot evaluate output against standards you have not made explicit.
  • Each layer of your practice, Product, Process, and Performance, runs its own Description and Discernment loop.
  • Process standards live at the step level: that is what lets you judge whether AI at a given step served the work or undermined it.
  • Performance here means your behavior as a working creator, and is the layer most affected by AI over time.

Exercises

Practice Articulation Workbook

Put your own practice into words across what you make, how you make it, and how you work, then convert those descriptions into standards a peer could apply to work that is not yours. Finally, calibrate: test your standards against one of your older pieces to make sure they can actually tell adequate work from excellent.

Loading

Lesson reflection

  • Which layer was hardest to articulate, and why? What surprised you in your honest process map?

What's next

You now have a described practice and explicit standards. The next lesson points that toolkit at an actual decision: for one real piece of work, whether AI belongs, where, and what responsibilities follow.