Loading
In this lessonBy the end, you’ll be able to
  • Describe the four AI Fluency competencies
  • Recognize the Two Nested Loops and how both loops work in action
  • Understand how this course uses the loops differently: the inner loop to articulate your own practice, the outer loop to make decisions about AI's role in it

Already taken AI Fluency: Framework and Foundations? The video will be familiar and you are welcome to skim it. The exercise is new and specific to creative practice, and we recommend doing it even if you skip the video, as the next lessons build directly on it.

The 4D Framework

Loading

The 4D Framework · 12 min

SummaryTranscript

This video introduces the AI Fluency Framework: the ability to interact with AI systems in ways that are effective, efficient, ethical, and safe. The framework breaks fluency into four interconnected competencies: Delegation, Description, Discernment, and Diligence. It examines each competency and demonstrates how they form the Two Nested Loops.

Key takeaways

  • AI Fluency is interacting with AI systems in ways that are effective, efficient, ethical, and safe.
  • The 4D Framework is four interlocking competencies: Delegation, Description, Discernment, and Diligence.
  • The competencies form Two Nested Loops: Description and Discernment run inside the work; Delegation and Diligence run around it.

Exercises

Part I: The Loops in Motion

Watch the Two Nested Loops play out in a real creative project. Step through six moments with Maya as she develops a mini-comic, name the competency each one shows and then see how the inner and outer loops nest. Finish by finding the same loops in a collaboration of your own.

Loading

Part II: Now find your own loops

This is the part you do. Think of a collaboration of your own: with an AI system, with a human (an editor, printer, contractor, co-writer), or one of each.

  1. Where do you run the inner loop: describing what you want, evaluating what comes back, refining? Where does that loop break down?
  2. Where does the outer loop operate: the decisions about what gets handed over and what stays yours, and the responsibilities you carry when the work goes into the world?
  3. How do the two loops interact in your practice?
  4. If you compared a human collaboration with an AI one, what did the human collaborator do that you had to do yourself?

Lesson reflection

  • In your own collaboration, which loop runs more deliberately, and which mostly runs on instinct?

What's next

In the next lesson, we put the inner loop to work on your own practice. You will describe what you make, how you make it, and how you work, then convert those descriptions into standards you can evaluate against.