Loading
In this lessonBy the end, you’ll be able to
  • Analyze any creative work through the Creative Value Lens and understand how the dimensions interact with each other
  • Better answer the authenticity question: "if AI touched it, is it still mine?"
  • Surface mismatches between what you value and what your audience or market values

The Creative Value Lens

Loading

The Creative Value Lens · 10 min

SummaryTranscript

This video introduces the first analytical tool, the Creative Value Lens, which names three kinds of value creative work produces: Creative Expression, Human Connection, and Distinctiveness. It examines each dimension, how they interact, and how authenticity relates to the value of creative work.

Key takeaways

  • Expression is the experience the work produces.
  • Connection is the relationship it facilitates.
  • Distinctiveness is what makes it unlike any other work.
  • Authenticity has two parts, the decisions in the work itself and what the audience perceives, and it ties most directly to Connection.
  • The dimensions push and pull on each other, and introducing AI changes them.
  • Mismatches between your priorities and your audience's priorities are worth naming.

Exercises

Your Work Through the Lens

Run the Creative Value Lens on three real pieces of your own work. For each, rate Expression, Connection, and Distinctiveness and say why in terms specific to that piece, not the category it belongs to. Then hunt for one mismatch between what you value and what your audience or market values, and rehearse one trade-off where pushing one dimension harder would cost another.

Loading

Lesson reflection

  • Which rating was hardest to justify, and was the difficulty in the work or in your honesty about it?
  • Which dimension would hurt most if it changed without your noticing?

What's next

The Value Lens describes what your work is for. The next lesson introduces its partner, the Production Lens, which describes what it costs to make.