Loading

Welcome to AI Fluency for creative work

Lesson 115 min
In this lessonBy the end, you’ll be able to
  • Understand who this course is for and what it will and won't do
  • Recognize the course's central stance: begin without AI, and let analysis determine whether and how to opt in
  • Name the concerns this course is designed to help you navigate

Welcome to AI Fluency for Creative Work

Loading

Welcome to AI Fluency for Creative Work · 5 min

SummaryTranscript

This video frames the moment creators are in and sets the central stance of the course: begin with no AI use, and from there use the analytical tools introduced in the course to make informed, intentional decisions about AI use in your creative practice.

Key takeaways

  • The starting place is no AI; using the tools in this course, you determine whether and how to use AI in your practice.
  • "No AI" and "AI integration" are both legitimate outcomes. What matters is that the outcome is the result of analysis, not a default.
  • The work of the course is upstream of prompting: by the time you write a prompt, the important decisions have already been made.

The course builds in stages, each adding a tool you will use on your own work.

Exercises

Starting Position Snapshot

Before you work through the course, capture where you stand today. In a few honest notes, describe your current relationship to AI in your creative work, name which of the five concerns resonates most and the experience or fear behind it, and write one sentence on what you want to be able to do by the end. You will return to this snapshot in the final lesson to see what changed.

Your gut stance. In one paragraph, describe your current relationship to AI in your creative work: curious, hostile, already using it, avoiding it, conflicted, whatever is true. Don't polish it.

Part I: Which concern is yours? The video named five patterns. Which resonates most, and what specific experience or fear sits behind it?

  • Authenticity anxiety
  • Dependence
  • Settling for good enough
  • Slop fatigue and guilt by association
  • "What I do is worthless"

Part II: What you want. Write one sentence: "By the end of this course, I want to be able to..."

Lesson reflection

  • Where did your current stance on AI come from: analysis, experience, or the surrounding discourse?

What's next

In the next lesson, we pick up the first analytical tool: the Creative Value Lens, which gives you vocabulary for what your work is for.